# Claude Code setups

How people on the team actually configure Claude Code. Each subdirectory holds one kind of setup:

- [`hooks/`](hooks/) — hook examples
- [`claude-md/`](claude-md/) — real `CLAUDE.md` files with commentary
- [`settings/`](settings/) — `settings.json` examples
- [`workflows/`](workflows/) — end-to-end personal setups that combine the above
- [`mods/`](mods/) — mods: plugins that change what Claude Code does or draw their own UI

Every entry follows [`_template/README.md`](../_template/README.md) and the [pre-flight checklist](../_template/PREFLIGHT.md). These are personal setups shared as-is, not recommendations.
